Agentic work management platform | Powered by Claude

Asana

Get people and AI agents working as one team on your most critical work

Request to buy

Asana is the operating system for human-agent teams. Enterprises use it to run critical work across people, AI agents, and business systems, from plan to outcome. Claude powers Asana AI Teammates, so agents can reason through multi-step work inside your team’s workflows. Everything runs on the Asana Work Graph, so agents start with your team’s goals, projects, and history.

What you can do

  • Ready-to-go AI Teammates: Start with 30+ prebuilt AI Teammates for marketing, ops, and IT. They learn from your team’s feedback, so every workflow starts smarter than the last.
  • Human-agent handoffs: Agents do the work and send decisions that need judgment to the person who owns them. When people finish a step, agents pick up the next one.
  • Asana Dash: Surface priorities across meetings, emails, tasks, and conversations, so you know what needs your attention next.
  • AI automations: Build intake, routing, approvals, and status updates in AI Studio, with no code required.
  • Built-in governance: Every agent gets an identity, scoped permissions, spend limits, and an audit trail, so IT, Legal, and Finance can say yes.

How to buy Asana

Asana is available through the Claude Marketplace. If you have an existing Anthropic commitment, you can apply it here. Contact our team to find the right path for your organization.

By purchasing, deploying, accessing, or using this product, you agree to comply with the provider’s terms of service and the terms of any applicable open source software licenses bundled with the product. Providers are responsible for their product descriptions and product content. Anthropic does not warrant provider content is accurate, complete, or error-free.

Other products

Gamma

Turn ideas or existing content into polished presentations, documents, websites, and more in minutes.

Glean

Turn company context into answers and action with Glean Assistant and Glean Agents.

monday

Plan, run, and deliver every team’s work, with AI and agents that drive business results.