AI-native Application Security | Powered by Claude

Checkmarx

Find, prioritize, and fix vulnerabilities faster, with Claude-powered agents built for security and engineering teams.

Checkmarx is an application security platform used by security and development teams to find, prioritize, and fix vulnerabilities before code ships, scanning trillions of lines of code each year. Claude powers the reasoning behind Checkmarx Fusion, a hybrid code security engine and behind Checkmarx Triage and Remediation Assist prioritization and fix agents.

What you can do

  • Detection: Checkmarx Fusion SAST combines deterministic scanning with Claude’s reasoning to discover the most comprehensive set of vulnerabilities that are exploitable.
  • Prioritization: Triage Assist ranks every finding by real-world risk in your environment, so your team is working through a prioritized list of attackable vulnerabilities.
  • Remediation: Remediation Assist turns a prioritized vulnerability into a fix ready for review, so developers spend less time writing patches from scratch.
  • Unified view: The status of findings, triage, and remediation is tracked in Checkmarx One, so security and development teams are always looking at the same picture.

How to buy Checkmarx

Checkmarx is available through the Claude Marketplace. If you have an existing Anthropic commitment, you can apply it here. Contact our team to find the right path for your organization.

By purchasing, deploying, accessing, or using this product, you agree to comply with the provider’s terms of service and the terms of any applicable open source software licenses bundled with the product. Providers are responsible for their product descriptions and product content. Anthropic does not warrant provider content is accurate, complete, or error-free.

Other products

Chainguard

Secure your software supply chain with Chainguard, the trusted source for open source, built for engineers and AI agents.

CrowdStrike® Charlotte AI™

Accelerate outcomes with autonomous intelligence fueled by world-class expertise.

Cyera

Trust everything your AI can see and do. Secure your agents from the data layer up.