Software factory platform | Powered by Claude

Cosmos by Harness

Your software factory, ticket to production with agents working autonomously and humans in the loop.

Cosmos by Harness is a software factory that takes engineering work from ticket to production. Agents wake on events, a ticket being assigned or a pull request opening, do the work, and bring in your engineers only at the checkpoints you set. Claude powers the agents, grounded in your own codebase, tickets, and software delivery knowledge.

What you can do

  • Ticket to pull request. Assign a ticket or report a bug and agents plan the change, write the code and tests, and open a pull request.
  • Review that follows through. Every pull request gets a substantive first-pass review. When a reviewer comments or a check fails, an agent fixes it on the same pull request.
  • Pull request to production. A reviewed pull request is ready for Harness agents to test, secure, and deploy under the policies, checks, and approvals you already have.
  • Findings back to fixes. When a vulnerability, failed test, or regression turns up after code ships, Cosmos prepares a correction and verifies it against the required checks.
  • Human in the loop. You decide what agents may change, which checks must pass, and where a person approves.

How to link your billing in Cosmos by Harness

Cosmos by Harness supports linked billing (beta). If Anthropic bills your Claude Platform organization directly, you can link it in Cosmos by Harness. Anthropic then bills you for the Claude usage there, and you can use an existing Anthropic commitment or pay as you go. Some credits can’t be used. Any subscription Cosmos by Harness charges is billed separately.

By purchasing, deploying, accessing, or using this product, you agree to comply with the provider’s terms of service and the terms of any applicable open source software licenses bundled with the product. Providers are responsible for their product descriptions and product content. Anthropic does not warrant provider content is accurate, complete, or error-free.

Other products

Factory

Factory helps enterprises continuously build and operate production software through governed autonomous engineering.

Augment

The agent platform for engineering orgs, with expert agents on every stage of the lifecycle.

Base44

Teams in organizations can build, ship, and run their own internal apps, no developer required.