AI-native Cybersecurity Platform | Powered by Claude

CrowdStrike® Charlotte AI™

Accelerate outcomes with autonomous intelligence fueled by world-class expertise.

Request to buy

Charlotte AI is CrowdStrike's agentic security analyst, delivering agentic capabilities across the Falcon platform. Used by SOC teams, threat hunters, and IT admins, it enables teams to automate workflows across the security lifecycle, and orchestrates response actions across their security stack; combining turnkey CrowdStrike agents, AgentWorks for custom agent development, and Agentic SOAR for cross-platform orchestration and natural language interactivity. Powered by Claude, Charlotte AI brings advanced reasoning to complex investigations — pairing autonomous intelligence with the battle-tested judgment of an experienced responder. Every answer stays grounded in your own telemetry, detections, and security policies.

What you can do

Build custom agents with AgentWorks
Charlotte AI AgentWorks lets any team quickly build, test, deploy, and manage trusted security agents. Using natural language, defenders can set goals, define data, and control agent behavior — without writing code

Automate triage with battleground intelligence
Charlotte AI gets smarter with every threat stopped. Trained on decisions of elite analysts, Charlotte AI triages detections, filters false positives, and surfaces only what matters. Accelerate investigations with human-agent collaboration

Charlotte AI supercharges investigations, fusing analyst expertise with autonomous reasoning in a dynamic canvas. Guide investigations in real time — inject context, set priorities, and drive sharper, faster analysis.

Orchestrate your agentic security workforce
Charlotte Agentic SOAR combines the precision of security automation with the adaptability of agentic reasoning. Structured logic ensures consistency and control, while mission-ready agents think, decide and act in real time for agility when it matters most.

How to buy CrowdStrike® Charlotte AI™

CrowdStrike® Charlotte AI™ is available through the Claude Marketplace. If you have an existing Anthropic commitment, you can apply it here. Contact our team to find the right path for your organization.

By purchasing, deploying, accessing, or using this product, you agree to comply with the provider’s terms of service and the terms of any applicable open source software licenses bundled with the product. Providers are responsible for their product descriptions and product content. Anthropic does not warrant provider content is accurate, complete, or error-free.

Related products

Checkmarx

Find, prioritize, and fix vulnerabilities faster, with Claude-powered agents built for security and engineering teams.

Cyera

Trust everything your AI can see and do. Secure your agents from the data layer up.