Autonomous software engineering platform | Powered by Claude

Factory

Factory helps enterprises continuously build and operate production software through governed autonomous engineering.

Request to buy

Claude-powered Droids understand codebases and execute work across planning, coding, review, testing, documentation, incident response, and more. They operate across the terminal, IDE, web, desktop, and CI/CD, using context from repositories and connected tools

What you can do

  • Ship end-to-end work: Delegate features and fixes through tested implementation
  • Automate the SDLC: From planning and coding to review, incidents, and more
  • Maintain control: Use approvals, policies, and audit trails
  • Connect your tools: Jira, Notion, Slack, GitHub, and more
  • Deploy anywhere: Locally, in the cloud, in CI/CD, and more

How to buy Factory

Factory is available through the Claude Marketplace. If you have an existing Anthropic commitment, you can apply it here. Contact our team to find the right path for your organization.

By purchasing, deploying, accessing, or using this product, you agree to comply with the provider’s terms of service and the terms of any applicable open source software licenses bundled with the product. Providers are responsible for their product descriptions and product content. Anthropic does not warrant provider content is accurate, complete, or error-free.

Related products

Augment

The agent platform for engineering orgs, with expert agents on every stage of the lifecycle.

Base44

Teams in organizations can build, ship, and run their own internal apps, no developer required.

CodeRabbit

Turn AI-generated code into production-ready software with CodeRabbit's collaborative platform for engineering teams.