Context platform for enterprise AI | Powered by Claude

Glean

Turn company context into answers and action with Glean Assistant and Glean Agents.

Request to buy

Glean is the context platform for enterprise AI. It connects company knowledge, people, decisions, and workflows across systems, giving employees and AI agents the context they need to get work done.

With Claude models, Glean Assistant helps employees find answers and make decisions using company knowledge. Glean Agents use that context to complete multi-step tasks and take action across connected apps. Glean respects existing source permissions so information stays within the access boundaries your organization has set.

What you can do

  • Ground AI in company context: Glean’s Enterprise Graph connects company knowledge with the people, projects, and decisions behind it, helping Claude understand how work gets done.
  • Find answers and make decisions: Glean Assistant brings together information from connected systems to help employees answer questions and make informed decisions.
  • Complete work with agents: Build or use Glean Agents that pair Claude’s reasoning with company context to complete multi-step tasks across connected apps.
  • Get the right model for each task: Glean Model Hub provides access to Claude models. Glean Intelligence matches tasks to models based on performance and cost, while giving teams visibility into AI usage.
  • Keep AI within guardrails: Glean enforces existing source permissions, and Glean Protect adds sensitive-content detection and AI security controls.

How to buy Glean

Glean is available through the Claude Marketplace. If you have an existing Anthropic commitment, you can apply it here. Contact our team to find the right path for your organization.

By purchasing, deploying, accessing, or using this product, you agree to comply with the provider’s terms of service and the terms of any applicable open source software licenses bundled with the product. Providers are responsible for their product descriptions and product content. Anthropic does not warrant provider content is accurate, complete, or error-free.

Other products

Asana

Get people and AI agents working as one team on your most critical work

Gamma

Turn ideas or existing content into polished presentations, documents, websites, and more in minutes.

monday

Plan, run, and deliver every team’s work, with AI and agents that drive business results.