AI agent platform | Powered by Claude

Gumloop

Build, share, optimize and control AI agents across your company.

Gumloop lets anyone at a company build and use agents to automate their work. Teams can choose Claude as the model their agents use. Teams share agents, skills, and knowledge across the company. IT controls which models agents use, what data they can access, what actions they can take, and how much they can spend.

What you can do

  • Build agents together: Build, test and publish agents collaboratively. Improve them together with shared knowledge and skills.
  • Always on and proactive: Run agents in the cloud, on a schedule or when something happens in your apps. Bring agents into team chats and channels.
  • Self improvement: Agents review their runs and improve how they work. Score runs against the standards you set.
  • Artifacts: Turn agent output into versioned files, live dashboards, and interactive tools.
  • Stay in control: Control access, approved tools, models, data movement, and spend across the company.

How to link your billing in Gumloop

Gumloop supports linked billing (beta). If Anthropic bills your Claude Platform organization directly, you can link it in Gumloop. Anthropic then bills you for the Claude usage there, and you can use an existing Anthropic commitment or pay as you go. Some credits can’t be used. Any subscription Gumloop charges is billed separately.

By purchasing, deploying, accessing, or using this product, you agree to comply with the provider’s terms of service and the terms of any applicable open source software licenses bundled with the product. Providers are responsible for their product descriptions and product content. Anthropic does not warrant provider content is accurate, complete, or error-free.

Other products

Asana

Get people and AI agents working as one team on your most critical work.

Gamma

Turn ideas or existing content into polished presentations, documents, websites, and more in minutes.

Glean

Turn company context into answers and action with Glean Assistant and Glean Agents.