Legal AI platform | Powered by Claude
Harvey
Research, draft, and review legal work faster, with agents built for lawyers.
Request to buyHarvey is the operating system for legal and professional services. It is used by global law firms and Fortune 500 enterprises for contract analysis, due diligence, compliance, and litigation. Powered by Claude, Harvey gives your team a direct path to handling complex legal workflows with purpose-built AI. Everything stays grounded in your firm's documents, precedents, and trusted legal sources.
What you can do
- Drafting: Ask Harvey for a first draft of any legal document: a contract, brief, memo, or filing. It draws from your precedents and adapts to the matter, so lawyers start with something real.
- Document analysis: Upload contracts, filings, or case materials and ask questions across thousands of documents at once. Harvey reads across all of them, answers your questions, and shows exactly where in the documents it found support.
- Legal research: Search across 500+ legal sources in 60+ jurisdictions and get a clear answer with citations your team can verify.
- Contract review: Run any agreement against your playbook and get a redline in minutes. You see what to push on before you get to the table.
- Workflow automation: Set up agents to handle multi-step tasks: due diligence reports, disclosure reviews, regulatory filings. Your team handles the judgment calls; Harvey handles the rest.
How to buy Harvey
Harvey is available through the Claude Marketplace. If you have an existing Anthropic commitment, you can apply it here. Contact our team to find the right path for your organization.
By purchasing, deploying, accessing, or using this product, you agree to comply with the provider’s terms of service and the terms of any applicable open source software licenses bundled with the product. Providers are responsible for their product descriptions and product content. Anthropic does not warrant provider content is accurate, complete, or error-free.



