Agentic Engineering Platform | Powered by Claude

Kilo by Anaconda

Plan, write, debug, and review code across Kilo Desktop, VS Code, JetBrains, and the CLI.

Kilo by Anaconda is an AI coding agent that developers and engineering teams use to plan, write, debug and review code. Teams run Kilo with Claude models to handle multi-step changes, refactors and pull request reviews. Everything stays grounded in your own codebase, environments and approved models.

What you can do

  • One agent across your workflow: Work in VS Code, JetBrains, the CLI or Kilo Desktop, and your sessions and context follow you. You describe a task once instead of re-explaining it in every tool.
  • Code, analyze, and build with AI: Write code with an agent, run notebooks and manage conda environments in one app, with access to 19,000 vetted packages.
  • Governance built in: Your org sets model allowlists, regions and team budgets once, and SSO, OIDC and SCIM are already set up. Developers can use approved models without filing a request.
  • Audit and cost control: See what the agent changed and why, and track spend by team.

How to link your billing in Kilo by Anaconda

Kilo by Anaconda supports linked billing (beta). If Anthropic bills your Claude Platform organization directly, you can link it in Kilo by Anaconda. Anthropic then bills you for the Claude usage there, and you can use an existing Anthropic commitment or pay as you go. Some credits can’t be used. Any subscription Kilo by Anaconda charges is billed separately.

By purchasing, deploying, accessing, or using this product, you agree to comply with the provider’s terms of service and the terms of any applicable open source software licenses bundled with the product. Providers are responsible for their product descriptions and product content. Anthropic does not warrant provider content is accurate, complete, or error-free.

Other products

Factory

Factory helps enterprises continuously build and operate production software through governed autonomous engineering.

Augment

The agent platform for engineering orgs, with expert agents on every stage of the lifecycle.

Base44

Teams in organizations can build, ship, and run their own internal apps, no developer required.