Legal work platform | Powered by Claude

Legora

Run matters end to end, across jurisdictions and languages.

Use Legora aOS™, the agentic operating system for legal work, to run entire matters end-to-end across jurisdictions, languages, and every stage of legal work.

What you can do

  • Legal research: Search across regulatory sources and case law, and get findings organized by jurisdiction.
  • Contract review: Identify deviations from standard terms and get a prioritized list of issues to address.
  • Due diligence: Review transaction documents at volume and flag what needs a closer look.
  • Drafting: Generate first drafts of agreements and memos that reflect your firm's own conventions.

How to buy Legora

Legora is available through the Claude Marketplace. If you have an existing Anthropic commitment, you can apply it here. Contact our team to find the right path for your organization.

By purchasing, deploying, accessing, or using this product, you agree to comply with the provider’s terms of service and the terms of any applicable open source software licenses bundled with the product. Providers are responsible for their product descriptions and product content. Anthropic does not warrant provider content is accurate, complete, or error-free.

Other products

Harvey

Research, draft, and review legal work faster, with agents built for lawyers.

Factory

Factory helps enterprises continuously build and operate production software through governed autonomous engineering.

AirOps AI Marketing Platform

Turn AI discovery into revenue with AEO strategy, multichannel execution, and agents for marketers.