Self-Updating Documentation Platform | Powered by Claude

Mintlify

Give customers and their AI agents accurate answers from documentation that updates itself.

Mintlify is a knowledge platform that companies use to create and share documentation and internal knowledge with customers, internal teams, and AI agents. Claude powers Mintlify's assistant and agent, so readers get clear answers and your docs keep up as your product changes. Every answer and update stays grounded in your own docs and API specs.

What you can do

  • Automatic docs updates: Mintlify's always-on agent connects to your code and the context around it, drafts doc updates when something changes, and opens a pull request for your review.
  • Assistant answers: Readers can ask the Mintlify Assistant questions about your docs and get answers that link to the pages behind them.
  • Docs drafting: Describe what you need, and the agent writes or edits pages in your team's style, then opens a pull request for review.
  • Docs in Claude: Every Mintlify site comes with an MCP server, so your users can search your docs from Claude while they work.

How to link your billing in Mintlify

Mintlify supports linked billing (beta). If Anthropic bills your Claude Platform organization directly, you can link it in Mintlify. Anthropic then bills you for the Claude usage there, and you can use an existing Anthropic commitment or pay as you go. Some credits can’t be used. Any subscription Mintlify charges is billed separately.

By purchasing, deploying, accessing, or using this product, you agree to comply with the provider’s terms of service and the terms of any applicable open source software licenses bundled with the product. Providers are responsible for their product descriptions and product content. Anthropic does not warrant provider content is accurate, complete, or error-free.

Other products

Factory

Factory helps enterprises continuously build and operate production software through governed autonomous engineering.

Augment

The agent platform for engineering orgs, with expert agents on every stage of the lifecycle.

Base44

Teams in organizations can build, ship, and run their own internal apps, no developer required.