AI analytics platform | Powered by Claude

Omni Analytics

Everyone can ask data questions through Omni's governed semantic model and context.

Omni is an AI analytics platform built on a governed semantic layer. Connect to Omni to bring the metrics, context, and permissions managed by your data team directly into Claude. Your Omni semantic model becomes Claude's knowledge of your data, to enable secure, governed, and consistent analytics workflows across your organization.

What you can do

  • Get reliable, consistent data answers: Humans and agents can query and build on top of a governed and collaborative foundation of logic and context about your data.
  • Increase agent efficiency: Claude reuses the metrics and joins defined in your semantic model instead of compiling every query from scratch.
  • Turn prototype dashboards into governed, shareable apps: Quickly build dashboards in Claude and turn them into live, interactive Omni apps that you can bring back inline with Claude.
  • Built-in security and content management: Every query runs with the user permissions defined in your data model, and dashboards and apps imported to Omni can be centrally managed.

How to link your billing in Omni Analytics

Omni Analytics supports linked billing (beta). If Anthropic bills your Claude Platform organization directly, you can link it in Omni Analytics. Anthropic then bills you for the Claude usage there, and you can use an existing Anthropic commitment or pay as you go. Some credits can’t be used. Any subscription Omni Analytics charges is billed separately.

By purchasing, deploying, accessing, or using this product, you agree to comply with the provider’s terms of service and the terms of any applicable open source software licenses bundled with the product. Providers are responsible for their product descriptions and product content. Anthropic does not warrant provider content is accurate, complete, or error-free.

Other products

ClickHouse Cloud

AI applications and real-time analytics, fully managed, with sub-second query performance at any scale.

Snowflake

Put accurate, governed AI to work on your enterprise data.

Factory

Factory helps enterprises continuously build and operate production software through governed autonomous engineering.