Agentic ERP | Powered by Claude

Rillet

The agentic ERP built for humans and AI agents to run finance together.

Rillet is the agentic ERP built for Continuous Close. Unlike traditional ERPs designed solely for humans, Rillet is built from the ground up for both humans and AI agents to work together.

Claude connects directly to Rillet, giving AI agents the context and tools to reason, execute multi-step accounting workflows, and take action. Every answer and action is grounded in your company’s live ledger, transactions, contracts, and accounting policies, with humans retaining control.

What you can do

  • Put agents to work on your close: Have AI agents execute multi-step accounting workflows, from bank reconciliations and accruals to flux analysis, with human review and approval.
  • Get instant financial intelligence: Ask questions about revenue, cash, spend, or balances and have agents investigate using live general ledger data and source transactions.
  • Delegate recurring accounting work: Describe an accounting process in plain English and have Aura Flow execute it on schedule, with every step logged.
  • Let Claude take action: Create invoices, record payments, and amend contracts directly through Claude, within existing permissions and controls.
  • Generate board-ready reporting: Have agents produce financial statements, investigate variances, and explain what changed and why, with every number traceable to the ledger.

How to buy Rillet

Rillet is available through Claude Marketplace. If you’re eligible, you can put a portion of your Anthropic commitment toward your purchase. Contact our team to find the right path for your organization.

By purchasing, deploying, accessing, or using this product, you agree to comply with the provider’s terms of service and the terms of any applicable open source software licenses bundled with the product. Providers are responsible for their product descriptions and product content. Anthropic does not warrant provider content is accurate, complete, or error-free.

Other products

BlackLine Systems

Audit-ready AI for every finance and accounting process, from close to cash.

Hebbia

Make every deal and investment decision with everything your firm knows.

Rogo

Work with an analyst who already knows the deal.