Creative AI platform | Powered by Claude

Runway

Generate, edit and scale any video or image you want with Runway Agent.

Request to buy

Runway Creative is an AI platform for generating and editing video, images and audio, used by more than 65 million creators. At its center is Runway Agent, powered by Claude, which turns a brief into a plan, builds the assets and assembles the finished piece. It all works from your own footage, product shots and brand assets.

What you can do

  • Create from a brief: Describe your product and audience. Runway Agent finds the angle, then builds ads, product videos and social posts sized for every placement.
  • Edit by asking: Want a punchier opening, a different voiceover or a new look? Tell Runway Agent and it revises the piece.
  • The right model for every task: Runway Agent picks the best image, video and audio model for each job, from Runway and other leading labs, so you don’t have to.
  • Scale what works: Runway Agent turns a winning ad into new hooks, formats and languages for every channel.
  • Finish what you start in Claude: Export animations from Claude Motion to Runway to add generated footage, voiceover and music.

How to buy Runway

Runway is available through the Claude Marketplace. If you have an existing Anthropic commitment, you can apply it here. Contact our team to find the right path for your organization.

By purchasing, deploying, accessing, or using this product, you agree to comply with the provider’s terms of service and the terms of any applicable open source software licenses bundled with the product. Providers are responsible for their product descriptions and product content. Anthropic does not warrant provider content is accurate, complete, or error-free.

Other products

Factory

Factory helps enterprises continuously build and operate production software through governed autonomous engineering.

AirOps AI Marketing Platform

Turn AI discovery into revenue with AEO strategy, multichannel execution, and agents for marketers.

Asana

Get people and AI agents working as one team on your most critical work