AI-Native Service Management | Powered by Claude
Serval
Resolve employee requests automatically with AI agents built for IT and enterprise service teams.
Serval is the AI-native service management platform that automates employee requests, onboarding and offboarding, just-in-time access, and more. Admins describe what they need in plain language and Catalyst, Serval’s AI agent powered by Claude, builds the workflow. The help desk agent then resolves requests in Slack or Microsoft Teams, using only workflows admins have approved and published.
What you can do
- Build workflows in plain language. Describe an automation and Catalyst drafts the code-based workflow for you to review and publish.
- Resolve requests where employees work. Handle password resets, MFA resets, and access requests in chat, without a human in the queue.
- Fix problems before they become tickets. Background agents find issues in your environment, trace root causes, and draft remediations.
- Automate access and employee lifecycle. Run just-in-time access, onboarding, and offboarding through deterministic, auditable workflows.
- Replace or extend your ITSM. Manage requests, incidents, problems, changes, and assets in Serval, or sync bi-directionally with your existing system.
How to buy Serval
Serval is available through Claude Marketplace. If you’re eligible, you can put a portion of your Anthropic commitment toward your purchase. Contact our team to find the right path for your organization.
By purchasing, deploying, accessing, or using this product, you agree to comply with the provider’s terms of service and the terms of any applicable open source software licenses bundled with the product. Providers are responsible for their product descriptions and product content. Anthropic does not warrant provider content is accurate, complete, or error-free.



