AI-powered Exposure Management | Powered by Claude

Tenable Hexa AI

Automate complex security workflows and transform exposure intelligence into continuous action.

Tenable Hexa AI is the agentic AI engine of the Tenable One Exposure Management Platform, orchestrating an autonomous fleet of AI agents to deliver an always-on defense and drive operational ROI. Use Hexa AI to coordinate complex workflows at machine speed, eliminate manual drudgery, and scale operations before attackers can exploit security gaps. Powered by Claude, Hexa AI enables an autonomous agent fleet to run on a scheduled cadence, automatically handling daily vulnerability triaging, health checks, and routine tasks without human delay.

What you can do

  • Always-on risk reduction: Set autonomous routines to execute critical exposure management tasks, staying ahead of threats even when your team is offline.
  • Apply frontier AI reasoning: Leverage Claude Mythos to apply adversarial reasoning against your vulnerability scan data to discover vulnerability chains that are viable in your environment, each with evidence and a fix to break it.
  • Complete manual tasks with machine speed. Eliminate friction-heavy manual work and execute routine operations like asset tagging and dashboard creation in seconds.
  • Buy only what you need: Add Tenable Hexa AI capacity in 1M-token packs, starting at 10M tokens a month.

How to buy Tenable Hexa AI

Tenable Hexa AI is available through Claude Marketplace. If you’re eligible, you can put a portion of your Anthropic commitment toward your purchase. Contact our team to find the right path for your organization.

By purchasing, deploying, accessing, or using this product, you agree to comply with the provider’s terms of service and the terms of any applicable open source software licenses bundled with the product. Providers are responsible for their product descriptions and product content. Anthropic does not warrant provider content is accurate, complete, or error-free.

Other products

Chainguard

Secure your software supply chain with Chainguard, the trusted source for open source, built for engineers and AI agents.

Checkmarx

Find, prioritize, and fix vulnerabilities faster, with Claude-powered agents built for security and engineering teams.

CrowdStrike® Charlotte AI™

Accelerate outcomes with autonomous intelligence fueled by world-class expertise.